# Pull Request

## Description

<!-- Provide a clear and detailed description of your changes. -->
<!-- For cookbook contributions, explain what the cookbook demonstrates and why it's valuable. -->

## Type of Change

<!-- Check all that apply by replacing [ ] with [x] -->

- [ ] New cookbook
- [ ] Bug fix (fixes an issue in existing cookbook)
- [ ] Documentation update
- [ ] Code quality improvement (refactoring, optimization)
- [ ] Dependency update
- [ ] Other (please describe):

## Cookbook Checklist (if applicable)

<!-- For new cookbooks or significant updates to existing ones -->

- [ ] Cookbook has a clear, descriptive title
- [ ] Includes a problem statement or use case description
- [ ] Code is well-commented and easy to follow
- [ ] Includes expected outputs or results
- [ ] Added entry to `registry.yaml` (run `/add-registry <notebook-path>` or add manually)

## Testing

<!-- Describe how you tested your changes -->

- [ ] I have tested this cookbook/change locally
- [ ] All cells execute without errors

## Additional Context

<!-- Add any other context, screenshots, or information about the pull request here -->
<!-- Link to related issues, documentation, or discussions -->

---

**Note:** Pull requests that do not follow these guidelines or lack sufficient detail may be closed. This helps us maintain high-quality, useful cookbooks for the community. If you're unsure about any requirements, please open an issue to discuss before submitting a PR.
